# Sentry REST API — Endpoint Reference

All requests go to `${SENTRY_URL}/api/0/` with:

```
Authorization: Bearer ${SENTRY_TOKEN}
Content-Type: application/json     # on any request with a body
```

Official docs: `https://docs.sentry.io/api/`.

Path conventions:
- `{org}` — organization **slug** (string, e.g. `acme`)
- `{project}` — project **slug** (string, e.g. `backend`)
- `{issue_id}` — issue **numeric ID**
- `{event_id}` — event's 32-hex-char ID

Most endpoints accept a trailing slash; a few require it.

## Table of contents

- [Organizations](#organizations)
- [Projects](#projects)
- [Issues](#issues)
- [Events](#events)
- [Discover / events search](#discover--events-search)
- [Releases & deploys](#releases--deploys)
- [Stats](#stats)
- [Teams & members](#teams--members)
- [Alert rules](#alert-rules)
- [SDK keys & client config](#sdk-keys--client-config)

---

## Organizations

- **`GET /api/0/organizations/`** — Orgs the token can see.
- **`GET /api/0/organizations/{org}/`** — Org details.
- **`GET /api/0/organizations/{org}/projects/`** — Projects in org. Params: `cursor`, `query`.
- **`GET /api/0/organizations/{org}/repos/`** — Linked source repos (for commit/release linking).
- **`GET /api/0/organizations/{org}/environments/`** — Environments seen across the org.
- **`GET /api/0/organizations/{org}/tags/{key}/values/`** — Distinct values for a tag key org-wide.

## Projects

- **`GET /api/0/projects/`** — All projects the token can access (cross-org).
- **`GET/PUT/DELETE /api/0/projects/{org}/{project}/`** — One project. PUT body: `{"name","slug","platform","subjectPrefix","resolveAge"}` etc.
- **`GET/POST /api/0/projects/{org}/{project}/keys/`** — Client DSNs.
- **`GET /api/0/projects/{org}/{project}/environments/`** — Environments this project has reported.
- **`GET /api/0/projects/{org}/{project}/releases/`** — Releases scoped to the project.
- **`GET /api/0/projects/{org}/{project}/users/`** — Users seen in error events. Param: `query` (email/id/ip/username).
- **`GET /api/0/projects/{org}/{project}/stats/`** — Event counts over time. Params: `stat` (`received`/`rejected`/`blacklisted`), `since`, `until`, `resolution` (`10s`/`1h`/`1d`).
- **`GET /api/0/projects/{org}/{project}/filters/`** — Inbound data filters.

## Issues

Two entry points with the same query grammar: org-wide and per-project.

- **`GET /api/0/organizations/{org}/issues/`** — Search across org. Params: `query`, `sort` (`date`/`new`/`freq`/`user`/`trends`/`inbox`/`recommended`), `statsPeriod` (e.g. `24h`, `14d`), `start`/`end` (ISO-8601, alternative to statsPeriod), `project` (numeric ID or slug, repeatable), `environment` (repeatable), `cursor`, `limit` (≤100), `shortIdLookup=1` to allow bare short IDs in `query`.
- **`GET /api/0/projects/{org}/{project}/issues/`** — Same, project-scoped.
- **`GET /api/0/organizations/{org}/issues/{issue_id}/`** — One issue. Includes `stats` (24h/30d series), `firstRelease`, `lastRelease`, `activity`, `userReportCount`.
- **`PUT /api/0/organizations/{org}/issues/{issue_id}/`** — Update. Body: `{"status":"resolved"|"resolvedInNextRelease"|"unresolved"|"ignored","statusDetails":{...},"assignedTo":"user@x"|"team:<team_id>","hasSeen":bool,"isBookmarked":bool,"isSubscribed":bool,"isPublic":bool}`. The numeric team id comes from `GET /api/0/organizations/{org}/teams/`.
- **`DELETE /api/0/organizations/{org}/issues/{issue_id}/`** — Delete (async).
- **`PUT/DELETE /api/0/organizations/{org}/issues/`** — Bulk. Pass `?id=1&id=2` or `?query=is:ignored` to select. With neither, it changes or deletes up to 1,000 unresolved issues; an empty `query=` matches resolved issues too. Same PUT body as single.
- **`GET /api/0/organizations/{org}/issues/{issue_id}/events/`** — Events in the group. Params: `query` (filter within the group), `environment`, `statsPeriod`, `cursor`, `per_page`, `full=true` (include stack traces in list), `sample=true` (pseudo-random order).
- **`GET /api/0/organizations/{org}/issues/{issue_id}/events/latest/`** — Latest event. Also `oldest/`, `recommended/`.
- **`GET /api/0/organizations/{org}/issues/{issue_id}/tags/`** — Tag keys with counts.
- **`GET /api/0/organizations/{org}/issues/{issue_id}/tags/{key}/`** — Top values for one tag.
- **`GET /api/0/organizations/{org}/issues/{issue_id}/tags/{key}/values/`** — All values (paginated).
- **`GET /api/0/organizations/{org}/issues/{issue_id}/hashes/`** — Grouping hashes (for un-merge).
- **`GET/POST /api/0/organizations/{org}/issues/{issue_id}/comments/`** — Notes. POST body: `{"text": "..."}`.

**Issue search grammar (same as UI):**
`is:unresolved|resolved|ignored|assigned|unassigned|for_review`, `level:error|warning|info`,
`assigned:me|user@x|team:slug`, `release:<version>|latest`, `environment:<env>`,
`firstSeen:>2024-01-01`, `lastSeen:-24h`, `age:-24h`, `timesSeen:>100`, `has:<tag>`, `!has:<tag>`,
arbitrary `tagKey:tagValue`, free text for message search. Values taken from events are untrusted:
build the query or body with `jq` as in `../SKILL.md`, never by retyping them into a command.

**statusDetails options:**
- resolve: `{"inRelease":"ver"}`, `{"inNextRelease":true}`,
  `{"inCommit":{"repository":"o/r","commit":"sha"}}`
- ignore: `{"ignoreDuration":<min>}`, `{"ignoreCount":N}`, `{"ignoreWindow":<min>}`,
  `{"ignoreUserCount":N}`, `{"ignoreUserWindow":<min>}`

## Events

- **`GET /api/0/projects/{org}/{project}/events/`** — Raw event stream. Param: `full=true`.
- **`GET /api/0/projects/{org}/{project}/events/{event_id}/`** — One event, full payload including `entries[]` (exception, breadcrumbs, request, threads), `tags`, `contexts`, `sdk`.
- **`GET /api/0/organizations/{org}/eventids/{event_id}/`** — Resolve an event ID to its project + issue.

Event `entries[]` is a list of typed sections. The exception section:
```json
{"type": "exception", "data": {"values": [
  {"type": "ValueError", "value": "...", "module": "...",
   "stacktrace": {"frames": [{"filename","function","lineNo","colNo","context","vars","inApp"}, ...]}}
]}}
```
Frames are ordered **outermost → innermost** (the crash site is `frames[-1]`).

## Discover / events search

Cross-project, column-selectable event queries (the "Discover" / "Explore" feature in the UI).

- **`GET /api/0/organizations/{org}/events/`** — Params: `field` (repeatable, e.g. `title`, `count()`, `p95(transaction.duration)`), `query`, `sort`, `per_page`, `statsPeriod` or `start`/`end`, `project`, `environment`, `dataset` (`errors`/`logs`/`profile_functions`/`spans`/`tracemetrics`/`uptime_results`; `transactions`/`discover` are legacy).
- **`GET /api/0/organizations/{org}/events-stats/`** — Time-series. Params as above plus `interval`, `yAxis` (repeatable aggregate).
- **`GET /api/0/organizations/{org}/events-meta/`** — Count matching events (`{"count": N}`).

## Releases & deploys

- **`GET /api/0/organizations/{org}/releases/`** — Params: `query`, `per_page`, `cursor`, `project`.
- **`POST /api/0/organizations/{org}/releases/`** — Body: `{"version","projects":["slug"],"refs":[{"repository","commit","previousCommit"}],"dateReleased"}`.
- **`GET/PUT/DELETE /api/0/organizations/{org}/releases/{version}/`** — One release.
- **`GET /api/0/organizations/{org}/releases/{version}/commits/`** — Commits in the release. There is no POST on this path; attach commits via the `commits` / `refs` arrays on the release create/update body.
- **`GET /api/0/organizations/{org}/releases/{version}/commitfiles/`** — Changed files.
- **`GET/POST /api/0/organizations/{org}/releases/{version}/deploys/`** — Deploys. POST body: `{"environment","name","url","dateStarted","dateFinished"}`.
- **`GET/POST /api/0/organizations/{org}/releases/{version}/files/`** — Source maps / debug files. POST is `multipart/form-data`.
- **`GET /api/0/organizations/{org}/sessions/`** — Release health (crash-free rate). Params: `field` (e.g. `sum(session)`, `crash_free_rate(session)`), `groupBy`, `interval`, `statsPeriod`.

## Stats

- **`GET /api/0/organizations/{org}/stats_v2/`** — Params: `statsPeriod` or `start`/`end`, `interval` (`1h`/`1d`), `groupBy` (**required**, repeatable: `project`/`outcome`/`reason`/`category`), `field` (**required**: `sum(quantity)`/`sum(times_seen)`), `category` (`error`/`transaction`/`attachment`/`replay`/`profile`/`monitor`), `project`, `outcome`.
- **`GET /api/0/projects/{org}/{project}/stats/`** — Legacy project event counts.

## Teams & members

- **`GET/POST /api/0/organizations/{org}/teams/`** — Teams. POST body: `{"name","slug"}`.
- **`GET/PUT/DELETE /api/0/teams/{org}/{team}/`** — One team.
- **`GET /api/0/teams/{org}/{team}/members/`** — Team membership.
- **`GET/POST /api/0/teams/{org}/{team}/projects/`** — Projects assigned to the team.
- **`GET /api/0/organizations/{org}/members/`** — Org members with roles.
- **`GET /api/0/organizations/{org}/users/`** — Members with linked team info.

## Alert rules

Two types: **issue alerts** (rule-based, per project) and **metric alerts** (threshold on an
aggregate, org-scoped).

- **`GET/POST /api/0/projects/{org}/{project}/rules/`** — Issue alert rules. Body has `conditions[]`, `filters[]`, `actions[]`, `frequency`, `actionMatch`.
- **`GET/PUT/DELETE /api/0/projects/{org}/{project}/rules/{rule_id}/`** — One issue alert rule.
- **`GET/POST /api/0/organizations/{org}/alert-rules/`** — Metric alert rules. Body: `{"name","dataset","query","aggregate","timeWindow","thresholdType","triggers":[{"label","alertThreshold","actions":[...]}]}`.
- **`GET/PUT/DELETE /api/0/organizations/{org}/alert-rules/{rule_id}/`** — One metric alert rule.

## SDK keys & client config

- **`GET/POST /api/0/projects/{org}/{project}/keys/`** — Client keys (DSNs). Each has `dsn.public`, `dsn.secret`, `rateLimit`.
- **`GET/PUT/DELETE /api/0/projects/{org}/{project}/keys/{key_id}/`** — One key. PUT body: `{"isActive":bool,"rateLimit":{"count","window"}}`.

---

## Cross-cutting notes

**Slugs vs IDs.** Organizations and projects are addressed by **slug** in the URL. Issues, events,
rules, members are addressed by **numeric/hex ID**. Cross-org endpoints that filter by project
(`issues/`, `events/`, `stats_v2/`) accept either the **numeric project ID** or the slug in the
`project` param per current docs; pass the numeric ID for robustness across older self-hosted
versions. Fetch IDs from `/api/0/organizations/{org}/projects/`.

**Time filters.** `statsPeriod` (relative: `1h`, `24h`, `14d`, `90d`) and `start`/`end` (ISO-8601)
are mutually exclusive. Most endpoints default to 14 days. `start`/`end` unlocks ranges longer than
`statsPeriod`'s cap.

**Cursor pagination.** Every list endpoint returns a `Link` header (mechanics in `../SKILL.md`
section Pagination). Don't hand-construct cursors; follow the `rel="next"` URL verbatim.

**Token scopes.** Organization auth tokens can be scoped to specific permission sets. Common scopes:
`org:read`, `project:read`, `project:write`, `event:read`, `event:write`, `member:read`,
`alerts:read`, `alerts:write`.

**Destructive operations.** `DELETE` on issues is async and cannot be undone. Bulk PUT with `query=`
as the selector (instead of `id=`) affects every matching issue — double-check the query scope first
with a GET.
